# Running Claude Managed Agents sandboxes on Kubernetes

This is the recipe for running the self-hosted sandboxes of Claude Managed
Agents (CMA) on a Kubernetes cluster, one gVisor pod per session, managed by
the [Agent Sandbox](https://github.com/kubernetes-sigs/agent-sandbox)
controller. [`../README.md`](../README.md) says what the dispatcher and the
sandbox pod each do; this file is how to install and run them.

The recipe installs with the Helm chart in `chart/`, named `cma-sandboxes`,
which each `sandboxes-v<version>` release publishes to
`oci://us-docker.pkg.dev/anthropic-public-registry/sandboxes/charts/cma-sandboxes`. One
release holds the sandboxes of one environment, in a namespace of its own.

## Layout

- `chart/` — the Helm chart `cma-sandboxes`: `values.yaml` documents every
  setting, `values.schema.json` refuses a misspelled one, and `examples/` has
  a complete settings file for each kind of cluster.
- `chart_test.go` — renders the chart with `helm` for each kind of cluster and
  checks what an install depends on.
- `install-agent-sandbox.sh` — installs the Agent Sandbox controller on a
  cluster other than GKE ([Install the controller](#install-the-controller)).

## Prerequisites

You need a cluster whose nodes can run gVisor, the Agent Sandbox controller,
a CNI that enforces NetworkPolicy, and `kubectl` 1.27 or newer and `helm` 3
or newer on the machine you install from. The settings this list names go in
the chart's settings file ([Install](#install), step 3).

**GKE.** Enable the Agent Sandbox add-on
(`gcloud beta container clusters update CLUSTER --enable-agent-sandbox`) and
add a GKE Sandbox node pool (`--sandbox type=gvisor`); on Autopilot the pool
is provisioned for you. The add-on serves `v1alpha1`, `v1beta1` or both, by
GKE version, and the chart asks the cluster
([Upgrading a GKE cluster](#upgrading-a-gke-cluster)).
The cluster must enforce NetworkPolicy: Dataplane V2 (Autopilot has it) or
Calico on a Standard cluster. A cluster on Cloud DNS for GKE, which is the
Autopilot default, sets `gke.dns: cloudDns`. A Standard cluster on kube-dns
that runs NodeLocal DNSCache, which new clusters do by default from
1.34.1-gke.3720000, sets `gke.dns: nodeLocalCache`
([Network egress](#network-egress)). The optional hostname egress
mode needs Dataplane V2.

**EKS.** Install the upstream Agent Sandbox controller with its extensions
([Install the controller](#install-the-controller)). Create a node group for
sandboxes with gVisor's `runsc` installed and registered as a containerd
handler named `runsc`, labelled and tainted
`cma.anthropic.com/sandbox-node=true`; with `platform: eks` the chart
registers the `gvisor` RuntimeClass against that group. Use a CNI that
enforces NetworkPolicy (the VPC CNI with network policy enabled, or Cilium).

**Anything else.** The upstream controller as above, a RuntimeClass for
gVisor or another sandboxed runtime, whose name goes in `runtimeClass.name`,
and a NetworkPolicy-enforcing CNI.

**Which controller version.** The chart works with upstream release v1.0.1
and with the add-on of GKE 1.35, 1.36 and 1.37. On a cluster other than GKE,
[install-agent-sandbox.sh](#install-the-controller) installs that release with
its image pinned by digest. The controller
creates every sandbox pod in the cluster, in every namespace, so treat a new
version as a change to the sandbox boundary. Before you move to one:

1. Compare its ClusterRoles and bindings with those of the version you run.
2. Read its release notes for changes to `SandboxTemplate`, `SandboxClaim`,
   `Sandbox` and the network policy the controller manages. The chart turns
   that policy off and ships its own, so a release that stops honouring
   `networkPolicyManagement: Unmanaged` changes what a sandbox can reach.
3. Upgrade a cluster that serves no sessions first, run `preflight` there
   ([Install](#install), step 4), and run one session.

Google upgrades the GKE add-on with the cluster, so step 3 is what you have
there: run `preflight` after every cluster upgrade. It reads the template as
the cluster stores it and dry-run-creates a sandbox, so a changed schema or
admission policy fails a check.

### Install the controller

On every cluster but GKE, which has the add-on, run the script once before the
chart, from a checkout of this repository at the tag of the sandboxes release you
install, `sandboxes-v<version>`, as a cluster administrator:

```sh
sh sandboxes/kubernetes/install-agent-sandbox.sh --context CONTEXT
```

It downloads the Agent Sandbox release's manifest, refuses it if its SHA-256
is not the recorded one, applies it with the controller's image pinned by
digest, and waits up to three minutes for the controller to start. It needs
`kubectl`, `curl`, `awk`, `mktemp`, `tr` and `sha256sum` or `shasum`.

If the cluster already has a controller or its CustomResourceDefinitions, the
script changes nothing and prints what it found, unless the controller's image
names the recorded digest. An image named by tag alone does not count.

Add `--replace` to put this script's version in place of a controller that you
installed with the script or with `kubectl apply`, or to finish a first run that
stopped part way. It installs without looking, even over a newer release or
beside a controller in another namespace, so first look with
`kubectl --context CONTEXT get deployments --all-namespaces`. Then download the
manifest from the address that `--help` prints, save a copy as `dry-run.yaml`,
and in the copy replace the controller's image with the one `--help` prints,
which carries the digest, or with your `--image` copy followed by `@` and that
digest. Ask the cluster what it would refuse. This changes nothing:

```sh
kubectl --context CONTEXT apply --server-side --dry-run=server -f dry-run.yaml
```

If the cluster refuses an object, do not use `--replace`: it would stop part
way. A line that begins `Warning: failed to migrate` is no refusal. After a
first run that stopped part way, an error that the namespace was not found is
expected. Also check that the manifest still serves every API version that
other applications use. Change a controller that Helm or another
tool manages with that tool alone.

Where GitHub or `registry.k8s.io` is out of reach, download the manifest
elsewhere, copy the image to your registry, and name both copies. `IMAGE` is
the image as `--help` prints it, and `COPY` is its name in your registry. A
copy with another digest leaves the controller in `ImagePullBackOff`. Pass the
same `--image` on every later run, or the controller moves back to
`registry.k8s.io`:

```sh
docker buildx imagetools create --tag COPY IMAGE
sh sandboxes/kubernetes/install-agent-sandbox.sh --context CONTEXT --manifest sandbox-with-extensions.yaml --image COPY
```

## Install

The chart takes its own version, which is the release's, as the tag of both
images, and pulls them from
`us-docker.pkg.dev/anthropic-public-registry/sandboxes`
([Images](../README.md#images)). To run images you built yourself, build them
from a checkout of this repository at the release's tag,
`sandboxes-v<version>`, push them under that version and name the registry in
`image.registry`:

```sh
TAG=<version>   # the release's version, which is the chart's
docker buildx build -f sandboxes/dispatcher/Dockerfile -t "REGISTRY/cma-dispatcher:$TAG" --push sandboxes
docker buildx build -t "REGISTRY/cma-sandbox:$TAG" --push sandboxes/image
```

1. Create the environment
   (`ant beta:environments create --config 'type: self_hosted'`) and an
   environment key for it, which the Console issues. Create the namespace and
   give it the two labels that hold every pod in it to the restricted Pod
   Security Standard; the chart does not create the namespace. Then load the
   key, the environment's id and the base URL into one Secret; the dispatcher
   is the only pod that mounts it:

   ```sh
   kubectl create namespace cma
   kubectl label namespace cma pod-security.kubernetes.io/enforce=restricted pod-security.kubernetes.io/enforce-version=latest
   kubectl -n cma create secret generic cma-environment \
     --from-literal=ANTHROPIC_ENVIRONMENT_KEY="$KEY" \
     --from-literal=ANTHROPIC_ENVIRONMENT_ID="$ENV_ID" \
     --from-literal=ANTHROPIC_BASE_URL="https://api.anthropic.com"   # or your custom base URL
   ```

   The chart takes only that Secret's name (`environment.secretName`), so the
   key can live in your own vault, under its audit and rotation. Have the
   External Secrets Operator, or a tool like it, write a Secret of that name
   with those three keys into the namespace, in place of the last command. The
   dispatcher reads the key when it starts, so restart it after the key
   changes ([Rotating the environment key](#rotating-the-environment-key)).

   Whoever holds the key can read every session in its environment and post
   tool results to it. Grant these rights in this namespace to as few people and
   service accounts as you can, because each can give its holder the key:
   reading or changing Secrets (the same Secret holds `ANTHROPIC_BASE_URL`,
   which decides where the dispatcher sends the key), creating pods or any
   object that makes them, changing a running pod, and running a command in
   the dispatcher's pod or adding a debug container to it.

2. Make the dispatcher's TLS certificate. One self-signed certificate is its
   own CA: the dispatcher serves it, the sandboxes trust it. Its name must be
   the Service address inside the namespace:

   ```sh
   openssl req -x509 -newkey ec -pkeyopt ec_paramgen_curve:P-256 -nodes -days 825 \
     -subj "/CN=cma-dispatcher.cma.svc" \
     -addext "subjectAltName=DNS:cma-dispatcher.cma.svc" \
     -keyout tls.key -out tls.crt
   kubectl -n cma create secret tls cma-dispatcher-tls --cert=tls.crt --key=tls.key \
     --dry-run=client -o yaml | kubectl apply -f -
   kubectl -n cma create configmap cma-dispatcher-ca --from-file=ca.crt=tls.crt \
     --dry-run=client -o yaml | kubectl apply -f -
   ```

   Renew before day 825 by running the same commands again and restarting
   the dispatcher; running sandboxes keep the old CA until they are replaced.

3. Write the settings file. Your choices go in one YAML file,
   `cma-values.yaml` in the commands below. This one is for a GKE cluster
   against `api.anthropic.com`:

   ```yaml
   platform: gke
   egress:
     clusterCIDRs:
       - 203.0.113.10/32        # the cluster's API endpoint
     cmaServer:
       public: true
   ```

   Three settings must come from you:

   | Setting | What to put there |
   |---|---|
   | `platform` | The kind of cluster: `gke` for GKE with the Agent Sandbox add-on, `eks`, or `generic` for any other cluster with the upstream controller. |
   | `egress.cmaServer` | Where the CMA server is, as exactly one of `public: true` (`api.anthropic.com`, or a custom base URL on a public address), `pods` (the `namespace` and `matchLabels` of a server in this cluster) and `cidr` (a server on a private address outside the cluster, such as `10.20.0.5/32`). With `pods` or `cidr`, `port` is the server's port. |
   | `egress.clusterCIDRs`, or `egress.clusterIsPrivate: true` | The cluster's API endpoint, and any range of yours outside the private ranges, so that sandboxes are kept off them. [Network egress](#network-egress) says how to find them and when `egress.clusterIsPrivate: true` takes their place. |

   Six more depend on the cluster and on how you admit images:

   | Setting | What to put there |
   |---|---|
   | `image.dispatcherDigest`, `image.sandboxDigest` | The two digests the release's notes list ([Images](../README.md#images)). The cluster then pulls exactly those images. Left out, it pulls them by the release's version tag. |
   | `image.registry`, `image.tag` | Only when the cluster pulls from a mirror or runs images you built: the registry you pushed both images to, and their tag when it is not the release's version. |
   | `gke.dns`, `gke.kubeDnsUpstreamIP` | On GKE, how the cluster serves DNS: `kubeDns` unless you change it. [Network egress](#network-egress) says when to change it. |
   | `gke.sandboxAPIVersion` | On GKE, the Agent Sandbox API version: `auto` unless you name `v1alpha1` or `v1beta1` ([Upgrading a GKE cluster](#upgrading-a-gke-cluster)). |
   | `runtimeClass.name`, `runtimeClass.create` | The RuntimeClass sandbox pods run under, `gvisor` unless you change it. `kubectl get runtimeclass` lists the cluster's. On `eks` the chart creates it for the `runsc` node group unless `runtimeClass.create` is `false`. |
   | `sandbox.workspace.storageClassName` | The StorageClass of each session's `/workspace` volume. Left out, it is the cluster's default class, the one `kubectl get storageclass` marks `(default)`. |

   Every other setting has a default, among them the sandbox's resources,
   idle timeout and volume size, the warm pool's size, the retention period,
   and the names of the two Secrets and the ConfigMap made above
   (`environment.secretName`, `tls.secretName`, `tls.caConfigMap`).
   `chart/values.yaml` documents each one, and `chart/examples/` has a
   complete file for each kind of cluster.

4. Install and check. `--wait` holds the command until the dispatcher is
   ready. `preflight` then runs from your own machine with your kubeconfig,
   not inside the pod, because it reads kinds (templates, RuntimeClasses,
   StorageClasses, the namespace, the Deployment) the dispatcher's Role does
   not grant; it needs the same three variables the Secret holds, at a base
   URL your machine can reach, and `-skip-network-probe` until the network
   probe exists (`../dispatcher/README.md` says how to build the binary and
   lists the checks). On GKE it also fails when the add-on's
   schema is too old to store `networkPolicyManagement`:

   ```sh
   helm install cma oci://us-docker.pkg.dev/anthropic-public-registry/sandboxes/charts/cma-sandboxes --version <version> --namespace cma -f cma-values.yaml --wait
   ANTHROPIC_ENVIRONMENT_KEY="$KEY" ANTHROPIC_ENVIRONMENT_ID="$ENV_ID" ANTHROPIC_BASE_URL="$BASE_URL" \
     cma-dispatcher preflight -namespace cma -skip-network-probe -claim-mode direct -api-version auto   # GKE
   ANTHROPIC_ENVIRONMENT_KEY="$KEY" ANTHROPIC_ENVIRONMENT_ID="$ENV_ID" ANTHROPIC_BASE_URL="$BASE_URL" \
     cma-dispatcher preflight -namespace cma -skip-network-probe   # eks, generic
   kubectl -n cma get sandboxwarmpool cma-sandbox        # READY should reach 2 (stays 0 on GKE)
   ```

   Nothing repeats these checks while the dispatcher runs. Run `preflight`
   again after any change to the cluster, its network plugin, the controller
   or the chart's settings.

Defaults worth knowing: on the upstream controller the warm pool keeps 2
pods ready (`sandbox.warmPoolSize`); on the GKE add-on the pool is empty and
each session's sandbox is created when its first work item arrives, which
took about eight seconds from creation to a running pod on a GKE Sandbox node
with the image already pulled. Each sandbox gets a 10 GiB `ReadWriteOnce`
volume at `/workspace` (`sandbox.workspace.size`), 2 GiB of scratch space at
`/tmp`, and 2 GiB at `/mnt/memory` for the session's memory stores. It
requests 0.5 CPU and 1 GiB and is limited to 2 CPU and 4 GiB
(`sandbox.resources`), and the worker stops 30 minutes after a session goes
idle (`sandbox.idleTimeout`). On the GKE add-on, whose `v1alpha1` template schema stores
no `volumeClaimTemplates`, the dispatcher puts the claim on each sandbox
itself, from the same two `sandbox.workspace` settings. Either way the volume
survives the idle suspend and is deleted with the sandbox, so a suspended
sandbox holds its disk until the session ends or the dispatcher deletes it
after `dispatcher.retentionDays` idle days, which the default of 0 turns off.

## What the chart refuses

Helm checks the settings file before it sends anything to the cluster, and
stops with a message that names the setting to fix. It refuses a setting it
does not know, so a misspelled name is an error and not a line Helm ignores.
It refuses an empty `egress.clusterCIDRs` unless `egress.clusterIsPrivate` is
`true`, so the API endpoint is never left reachable by omission. It refuses a
missing `platform`, an empty `image.registry`, one image's digest without the
other's, an `egress.cmaServer` that
names no location or more than one, and a GKE-only setting (`gke.dns:
cloudDns` or `nodeLocalCache`, a named `gke.sandboxAPIVersion`,
`egress.mode: fqdnGke`) on another platform.
It refuses `gke.dns: nodeLocalCache` without `gke.kubeDnsUpstreamIP`, and a
`sandbox.warmPoolSize` above 0 on `gke`, which keeps no warm pool. To run the
same checks and read the objects without touching the cluster, use
`helm template cma oci://us-docker.pkg.dev/anthropic-public-registry/sandboxes/charts/cma-sandboxes --version <version> --namespace cma -f cma-values.yaml`.
On `gke` that command writes the template and the warm pool at `v1alpha1`. For a
cluster that serves `v1beta1`, add
`--api-versions extensions.agents.x-k8s.io/v1beta1`.

## Network egress

With the default, `egress.mode: publicInternet`, the policies let a sandbox
reach the public IPv4 internet and cluster DNS and nothing else. The
`cma-sandbox-internet` policy allows everything outbound except the private
ranges (10/8, 172.16/12, 192.168/16, 100.64/10, and the link-local range that
holds the cloud metadata server); the `cma-sandbox-baseline` policy allows
DNS and, inbound, only the dispatcher. On `gke` the chart also denies
`gke.serviceCIDR`, by default 34.118.224.0/20, the Service range new GKE
clusters get, which is public address space. This is the whole egress
allowance on its own, since the template turns the controller's own managed
policy off.

Two entries are yours to add to the internet policy's `except` list before
the first session runs, and `egress.clusterCIDRs` is where they go: the
cluster's API endpoint as a `/32`, and any pod, service or node range of
yours that falls outside the blocked ranges.
`gcloud container clusters describe CLUSTER --format 'value(endpoint)'`
prints a GKE endpoint's address.
`aws eks describe-cluster --name CLUSTER --query cluster.endpoint` prints an
EKS endpoint's URL, and each address its host name resolves to goes in the
list. Set `egress.clusterIsPrivate: true` instead only when all of them
already sit inside the blocked ranges. Sandbox nodes must not carry public
addresses (use a private cluster or a private node pool), or their range goes
in that list too. The worker container checks at start that it cannot connect
to the cloud metadata address or the cluster's API Service address, and
refuses to run when it can; the check covers only those addresses, not the
control plane's own endpoint or any other range of yours.

Those policies do not govern traffic from a pod to the cluster's own nodes.
Kubernetes always allows traffic between a pod and the node it runs on, and
most policy engines do not apply address-range rules to cluster nodes, so the
ports a node listens on are closed on the nodes themselves, as
[Node isolation you own](#node-isolation-you-own) describes.

An API server on a private address is blocked by those same ranges, and the
sandboxes dial it directly for every session. The `cidr` or `pods` form of
`egress.cmaServer` opens it with a policy of its own,
`cma-sandbox-to-server`.

IPv6 egress is closed entirely, and the chart has no setting that opens it: a
cluster's IPv6 ranges are usually global addresses that no fixed except list
can name.

`egress.mode: fqdnGke` narrows egress to the addresses that named hosts
resolve to instead: the chart leaves out the internet policy, so
`egress.clusterCIDRs` may stay empty, and allows port 443 on each host in
`egress.fqdnGke.hosts`. The list must hold the CMA server's host, which is
`api.anthropic.com`, the default, unless you use a custom base URL, and every
host your agents' commands need, such as a package index or a git host,
because those commands run inside the sandbox. Use it for sessions that handle
sensitive data: a prompt-injected agent can send what it reads to any address
the sandbox can reach. The mode is not the default because it is GKE-only,
needs Dataplane V2 and is hostname-based: a connection to an IP the sandbox
never resolved, or to an address that a permitted name resolved to earlier, is
not matched by it. It filters where a sandbox connects, not what it sends.

The list controls where a sandbox may connect, not which names it may look up.
A sandbox can still ask the cluster's DNS to resolve any name, so code inside
it can send data out inside those lookups, to whoever runs the name server of
a domain it chooses. Unlike `publicInternet`, this mode also has no list of
excluded internal ranges: it trusts each listed name's DNS to say where that
host is. List only hosts whose DNS you trust.

On other platforms `publicInternet` is the only mode. Kubernetes lets traffic
through when any policy allows it, so a NetworkPolicy of your own cannot narrow
what `cma-sandbox-internet` allows.

`gke.dns` tells the chart how a GKE cluster serves DNS: `kubeDns`, the chart's
default, `cloudDns` on Cloud DNS for GKE, which Autopilot clusters use, or
`nodeLocalCache`. A Standard cluster runs NodeLocal DNSCache when
`gcloud container clusters describe CLUSTER --format 'value(addonsConfig.dnsCacheConfig.enabled)'`
prints `True`. On a kube-dns cluster with the cache, DNS queries from
gVisor pods to the kube-dns ClusterIP are dropped, because GKE Sandbox does
not support the cache's node-level interception, so `nodeLocalCache` points
the sandboxes at the cluster's `kube-dns-upstream` Service instead. Put the
address that
`kubectl -n kube-system get svc kube-dns-upstream -o jsonpath='{.spec.clusterIP}'`
prints in `gke.kubeDnsUpstreamIP`. The sandboxes get that nameserver and the
cluster's usual search list, which the fetch container needs because it dials
the dispatcher by its short Service name.

## A second environment and upgrades

A second environment is a second namespace, labelled the same way, with its
own Secret and its own certificate, whose name is that namespace's Service
address, and a second `helm install` into it with the same settings file.

On `eks`, leave `runtimeClass.create` out of that file. The first release
keeps creating the RuntimeClass, and every later release passes
`--set runtimeClass.create=false` on its own `helm install` and on every
`helm upgrade` of that release:

```sh
helm install cma-second oci://us-docker.pkg.dev/anthropic-public-registry/sandboxes/charts/cma-sandboxes --version <version> --namespace cma-second -f cma-values.yaml --set runtimeClass.create=false --wait
```

A RuntimeClass belongs to the whole cluster, the first release created it,
and Helm refuses to create an object another release owns. With
`runtimeClass.create: false` in the shared file instead, the first release's
next upgrade would remove the RuntimeClass that the sandboxes of every
environment run under.

On `gke` the 0.1.0 dispatcher image does not start under the newer chart, so
move pinned digests or `image.tag` in the same upgrade, and read
[Upgrading a GKE cluster](#upgrading-a-gke-cluster) first.

To upgrade, run `helm upgrade` with the newer release's version and the same
settings file, then run `preflight` again, built from that release's tag:

```sh
helm upgrade cma oci://us-docker.pkg.dev/anthropic-public-registry/sandboxes/charts/cma-sandboxes --version <newer version> --namespace cma -f cma-values.yaml --wait
```

The newer chart names the newer images by its own version. If your settings
file holds the two digests, replace them with the newer release's, or the old
images keep running. If you mirror the
images or build your own, push the newer ones under the newer release's
version first, and if your settings file sets `image.tag`, change it to that
tag. Pushed under the tag the cluster already runs, they restart nothing, the
old images keep running, and `helm upgrade` still reports success. On `gke`,
a 0.1.0 dispatcher image stops instead, in both cases, unless
`gke.sandboxAPIVersion` is `v1alpha1`.

## Upgrading a GKE cluster

Move each Helm release to the `v1beta1` Agent Sandbox API before the cluster
reaches GKE 1.37.2-gke.1325000, which removes `v1alpha1`. GKE 1.35 serves
`v1alpha1` alone, and GKE serves both from 1.36.3-gke.1767000. The chart takes
`v1beta1` at a `helm install` or `helm upgrade` on a cluster that serves it, and
the dispatcher takes it when it starts. Release 0.1.0 uses `v1alpha1` alone.
A cluster already on 1.37.2-gke.1325000 or a later version
needs the passages after step 3 in place of the steps.
This command lists what the cluster serves:

```sh
kubectl api-versions | grep agents.x-k8s.io
```

Google warns that sandboxes not yet moved to `v1beta1` can stop working after an
upgrade to 1.36.3-gke.1767000 or later. Make that upgrade yourself when few
sessions are running, and take the steps below as soon as the command lists both
versions.

A maintenance exclusion keeps GKE from upgrading the cluster before you are
ready. "No minor upgrades" is enough on 1.35, and on 1.36 from
1.36.3-gke.1767000. A cluster on an earlier 1.36 patch, or on 1.37, needs "no
upgrades", which lasts 90 days at most. To choose when the move to `v1beta1`
happens, set `gke.sandboxAPIVersion: v1alpha1` and run `helm upgrade` before
the cluster serves both versions, and remove the setting in step 1.

1. Delete the warm pool, which is empty on GKE. What the earlier controller
   recorded on it would stop a later `helm upgrade`. Move the digests or
   `image.tag` if you set them. Helm 4.0.0 to 4.1.0 deletes an object whose
   API version changes, so the chart refuses any upgrade with it while both
   versions are served. Then restart the dispatcher:

   ```sh
   kubectl -n cma delete sandboxwarmpool cma-sandbox
   helm upgrade cma oci://us-docker.pkg.dev/anthropic-public-registry/sandboxes/charts/cma-sandboxes --version <newer version> --namespace cma -f cma-values.yaml --wait
   kubectl -n cma rollout restart deployment cma-dispatcher
   ```

2. Store every Agent Sandbox object in the cluster as `v1beta1`, which an empty
   patch does. Once GKE removes `v1alpha1`, an object still stored that way
   cannot be read or deleted, and listing its type across the cluster fails. If
   another application uses Agent Sandbox on the cluster, migrate its objects
   first, as the project's
   [migration guide](https://agent-sandbox.sigs.k8s.io/docs/getting_started/api-migration-guide/)
   says:

   ```sh
   for type in sandboxes.agents.x-k8s.io sandboxclaims.extensions.agents.x-k8s.io sandboxtemplates.extensions.agents.x-k8s.io sandboxwarmpools.extensions.agents.x-k8s.io; do
     kubectl get "$type" -A -o jsonpath='{range .items[*]}{.metadata.namespace} {.metadata.name}{"\n"}{end}' |
       while read -r namespace name; do kubectl -n "$namespace" patch "$type" "$name" --type=merge -p '{}'; done
   done
   ```

   Run it again until every line ends in `patched (no change)`. If a patch is
   refused, fix that object first, because Kubernetes accepts the next command
   without checking how objects are stored.

   Then take `v1alpha1` off the stored versions that each of the four resource
   types records. This changes the whole cluster, so run it once, as a cluster
   administrator. Kubernetes never does so by itself. While a type records
   `v1alpha1`, GKE 1.37.2-gke.1325000 cannot update it, and the cluster refuses
   every new sandbox:

   ```sh
   for type in sandboxes.agents.x-k8s.io sandboxclaims.extensions.agents.x-k8s.io sandboxtemplates.extensions.agents.x-k8s.io sandboxwarmpools.extensions.agents.x-k8s.io; do
     kubectl patch crd "$type" --subresource=status --type=merge -p '{"status":{"storedVersions":["v1beta1"]}}'
   done
   ```

3. Point what existing sandboxes own at the new version. Without this step,
   once `v1alpha1` is gone, Kubernetes leaves a volume or a Secret behind when
   it deletes the sandbox:

   ```sh
   for object in $(kubectl -n cma get pvc,secrets,pods,services -o jsonpath='{range .items[?(@.metadata.ownerReferences[0].apiVersion=="agents.x-k8s.io/v1alpha1")]}{.kind}/{.metadata.name} {end}'); do
     kubectl -n cma patch "$object" --type=json -p '[{"op":"replace","path":"/metadata/ownerReferences/0/apiVersion","value":"agents.x-k8s.io/v1beta1"}]'
   done
   ```

Each of the four Agent Sandbox resource types records the versions its objects
have been stored as. If the cluster reached 1.37.2-gke.1325000 while a type
still recorded `v1alpha1`, GKE cannot update that type. `kubectl api-versions`
goes on printing both versions, and no session gets or resumes a sandbox. The
dispatcher's log then has `failed to convert object version` and
`connection refused`. This command prints what one type records:

```sh
kubectl get crd sandboxes.agents.x-k8s.io -o jsonpath='{.status.storedVersions}'
```

If the first command of step 2 patched every object in the cluster on
1.36.3-gke.1767000 or a later 1.36 version, run the last command of step 2. GKE
tries its update of the types about once a minute. The update is done
when `kubectl api-versions` prints `v1beta1` alone. A release that skipped step 1
then needs the commands below. If the first command did not patch every object,
some may still be stored as `v1alpha1`, and the last command could leave every
object of their type unreadable, so ask Google Cloud support before you run it.

If GKE removed `v1alpha1` before step 1, `kubectl api-versions` prints `v1beta1`
alone and `helm upgrade` stops with `no matches for kind "SandboxTemplate"`.
Run the commands below in place of step 1, and only once that command no longer
prints `v1alpha1`. They delete the two
objects Helm cannot update and its history of the release, and install over the
remaining objects. They delete no sandbox, volume or network policy. Remove
`gke.sandboxAPIVersion`, and keep every other `egress` and `gke` setting as the
release has it, because this install removes no policy that other settings
would drop. No session gets or resumes a sandbox until the commands finish:

```sh
kubectl -n cma delete sandboxtemplate,sandboxwarmpool cma-sandbox --ignore-not-found
kubectl -n cma delete secret -l owner=helm,name=cma
helm install cma oci://us-docker.pkg.dev/anthropic-public-registry/sandboxes/charts/cma-sandboxes --version <newer version> --namespace cma -f cma-values.yaml --wait
kubectl -n cma rollout restart deployment cma-dispatcher
```

Then run step 3. A volume whose sandbox was deleted before that step stays
until you delete it: compare `kubectl -n cma get pvc` with
`kubectl -n cma get sandboxes`.

## Rotating the environment key

1. Create a new key for the same environment in the Console.
2. Replace it in the Secret and restart the dispatcher, which is the only
   reader:

   ```sh
   kubectl -n cma create secret generic cma-environment \
     --from-literal=ANTHROPIC_ENVIRONMENT_KEY="$NEW_KEY" \
     --from-literal=ANTHROPIC_ENVIRONMENT_ID="$ENV_ID" \
     --from-literal=ANTHROPIC_BASE_URL="$BASE_URL" \
     --dry-run=client -o yaml | kubectl apply -f -
   kubectl -n cma rollout restart deployment/cma-dispatcher
   ```

3. Revoke the old key once the sessions that started under it have gone
   idle. Session tokens already handed to sandboxes were issued under the old
   key, and where revoking a key also ends the tokens issued under it, those
   sessions lose their work in progress.

## Removal

The chart's network policies are what confine a running sandbox, so they go
after the last sandbox. The sandboxes the dispatcher made for sessions, and
their volumes, are not part of the Helm release: `helm uninstall` on its own
takes the policies and leaves those sandboxes running, free to reach the
metadata server, the cluster's API endpoint and the private ranges. Remove in
this order:

```sh
# 1. Stop the dispatcher, so it makes no new sandboxes:
kubectl -n cma scale deployment cma-dispatcher --replicas=0
# 2. Delete the warm pool and every sandbox claim, and on gke every sandbox:
kubectl -n cma delete sandboxwarmpool cma-sandbox
kubectl -n cma delete sandboxclaims --all
kubectl -n cma delete sandboxes --all          # gke only
#    Wait for the garbage collection: repeat this until it finds nothing.
kubectl -n cma get sandboxes,pods,pvc
# 3. Uninstall the release, which takes the network policies:
helm uninstall cma --namespace cma
# 4. Delete the namespace:
kubectl delete namespace cma
```

Step 2 lets the controller release the sandboxes and their volumes, and it is
done when the check prints `No resources found in cma namespace.` A remaining
claim keeps its volume, and a `Retain` storage class keeps the backing disk.
In step 3 Helm skips the warm pool, which is already gone, and takes the rest
of the release: the dispatcher, the network policies, and what the chart
keeps outside the namespace. Outside the namespace it keeps the cluster-wide
binding that lets the dispatcher ask the cluster who a sandbox's token belongs
to and, on `eks`, the RuntimeClass when this release created it, so remove
that release last. Revoke the environment key if the environment is not
moving elsewhere.

## Node isolation you own

gVisor is the boundary between model-authored commands and the node's
kernel, and the chart can only ask for it. The rest is cluster
configuration:

- Run sandboxes on their own node pool, tainted so nothing else lands
  there, and keep the dispatcher and any other workload off it.
- Give the sandbox nodes the least cloud identity you can: a node IAM role
  or service account with no permissions beyond pulling images and writing
  logs. On EKS set the instance metadata hop limit to 1 (IMDSv2 only) so a
  pod cannot reach the node's credentials even if a policy slips; on GKE use
  metadata concealment or Workload Identity, which the sandbox nodes need
  anyway.
- A sandbox must not be able to connect to the ports a node listens on,
  and NetworkPolicy cannot enforce that. What a sandbox finds there is the
  kubelet, which asks for credentials, sshd, and above all any node agent a
  DaemonSet puts on the pool (DaemonSets usually tolerate the pool's
  taint), many of which listen without authentication. On sandbox nodes
  whose boot you control (an EKS node group with your own launch template,
  or your own Kubernetes), run this at every boot before the kubelet
  starts, for example from a systemd unit the node's user data installs, and
  make the kubelet's start depend on that unit, so that a node without the
  rules runs no sandbox:

  ```sh
  for tables in iptables ip6tables; do
    $tables -w -t mangle -I PREROUTING 1 -i eni+ -m addrtype --dst-type LOCAL -m conntrack --ctstate NEW -j DROP
    $tables -w -I INPUT 1 -i eni+ -m conntrack --ctstate NEW -j DROP
  done
  ```

  `eni+` matches the host side of every pod's network interface under the
  AWS VPC CNI; another network plugin uses another prefix, which `ip link`
  on a node shows. The first rule drops each connection a pod opens to an
  address its node holds, node ports of NodePort and LoadBalancer Services
  included. The second drops each connection that ends at the node once
  kube-proxy has rewritten its destination. Neither touches the node's own
  probes of its pods. Install the IPv6 pair even on an IPv4 cluster, because
  pod interfaces have link-local IPv6 addresses. Only sandboxes run on these
  nodes, so nothing they need is lost, with two exceptions, where the node
  holds an address sandboxes use. With NodeLocal DNSCache, insert a rule with
  `-j ACCEPT` ahead of each of the two for the cache's address on port 53,
  for UDP and for TCP. With kube-proxy in IPVS mode, do the same for the
  cluster DNS Service's address on port 53, the `cma-dispatcher` Service's
  address on TCP port 8443, and a server in the cluster on its Service's
  address and port. Have each rule name one address, one protocol and one
  port, because a rule that accepts an address on every port opens the
  kubelet too. On GKE, where the nodes' boot
  is not yours and Dataplane V2 leaves every node's ports reachable, keep
  DaemonSets whose agents listen without authentication off the cluster or
  off the sandbox pool.
- Keep gVisor and the node kernel current; a sandbox escape is a
  gVisor or kernel bug, and both projects ship fixes regularly.
- Revisit `egress.clusterCIDRs` when the cluster's IP ranges change.

## Known gaps

- The worker needs `ant` 1.32.0 or later, the first release that reads the
  work item's secret payload from `ANTHROPIC_WORK_SECRET_FILE` and runs
  without an environment key; `../image/Dockerfile` pins a release that
  does. An older `ANT_VERSION` builds an image whose worker refuses to start.
- Both images leave four root certificates out of their trust store: emSign
  ECC Root CA - G3, emSign Root CA - C1, emSign ECC Root CA - C3 and AAA
  Certificate Services. A program in them that reads the store
  cannot connect over TLS to a service whose certificate chain ends only at
  one of those roots.
- `egress.mode: fqdnGke` does not filter DNS lookups and has no list of
  excluded internal ranges ([Network egress](#network-egress)).
- A session token has a limited life. A sandbox still running a session when
  its token expires is dropped by the server, and the session's next message
  queues new work.
