# cma-sandboxes

The Helm chart for the Kubernetes recipe that [`../README.md`](../README.md) describes.
That file is the install guide; this one says what the chart holds.

One release installs the sandboxes of one environment into one namespace: the `cma-dispatcher` Deployment, Service and RBAC, the `cma-sandbox` ServiceAccount, SandboxTemplate and SandboxWarmPool, and the NetworkPolicies.
Object names are fixed, not prefixed with the release name, because the dispatcher's defaults, the certificate's name and the fetch container's URL assume them.
`platform` chooses everything that differs between kinds of cluster (`templates/_helpers.tpl`), and `../chart_test.go` renders each one.

## What you provide first

The chart installs none of these, and `../README.md` says how to make each.

- The Agent Sandbox controller and its resource types: the GKE add-on, or the upstream controller with its extensions.
- Nodes that run gVisor, and on a cluster other than EKS the RuntimeClass that names them.
- A CNI that enforces NetworkPolicy.
- The namespace, labelled `pod-security.kubernetes.io/enforce=restricted`.
- In that namespace: the environment Secret (`environment.secretName`), the dispatcher's TLS Secret (`tls.secretName`) and the CA ConfigMap (`tls.caConfigMap`).
  No value of this chart holds the environment key or a private key.

The two images come from `us-docker.pkg.dev/anthropic-public-registry/sandboxes`, at the chart's own version, unless `image.registry` and `image.tag` say otherwise.
`image.dispatcherDigest` and `image.sandboxDigest` pin them by digest.

## Render and install

```sh
helm template cma oci://us-docker.pkg.dev/anthropic-public-registry/sandboxes/charts/cma-sandboxes --version <version> --namespace cma -f my-values.yaml
helm install cma oci://us-docker.pkg.dev/anthropic-public-registry/sandboxes/charts/cma-sandboxes --version <version> --namespace cma -f my-values.yaml
```

`examples/` has one worked values file per platform.
On `gke` the template and the warm pool take `v1beta1` where the cluster serves it and `v1alpha1` otherwise, so `helm template` writes `v1alpha1` unless given `--api-versions extensions.agents.x-k8s.io/v1beta1`.
`gke.sandboxAPIVersion` names a version instead.
`values.yaml` documents every setting, and `values.schema.json` refuses a misspelled key.

The chart refuses to install while `egress.clusterCIDRs` is empty unless `egress.clusterIsPrivate` is true, so the API endpoint is never left reachable by omission.
IPv6 egress stays closed; no setting opens it.
